# MCP server (TypeScript) × Claude Managed Agents

A thin [MCP](https://modelcontextprotocol.io) server that wraps the Claude [Managed Agents](https://platform.claude.com/docs/en/managed-agents/overview) Sessions API, so Claude Desktop, Claude Code, **or** claude.ai can start and chat with the agents already in your workspace as if they were tools.

```
User ─▶ Claude (Desktop, Code, or claude.ai) ─▶ MCP: send_message + wait_for_idle ─▶ session
  ▲                                                                                    │
  └────────────────────────── agent's reply ◀─── stream-to-idle ◀──────────────────────┘
```

Nine tools. Eight are 1:1 with Managed Agents endpoints, and one (`wait_for_idle`) is the SSE to request/response shim. Same handlers, two transports.

This is the remote-control shape: every agent the server's credentials can reach, driven through the raw session primitives, from TypeScript, over stdio or HTTP. The other common shape publishes one agent as a purpose-built tool, such as `ask_research_specialist`, with per-caller keys and a continuation token for turns that outlast the client's timeout. Build that one to hand a single agent to other agent platforms. Use this one to operate your own workspace from a chat window.

## Quickstart

Needs [Bun](https://bun.sh/), the [`ant` CLI](https://platform.claude.com/docs/en/cli-sdks-libraries/cli/quickstart) 2.0 or later (`brew install anthropics/tap/ant`), and Anthropic auth: `ant auth login` once, or an API key from [platform.claude.com](https://platform.claude.com/).

```bash
cd managed-agents/mcp-server-typescript
bun install
claude "walk me through setting this up"   # reads skill.md and drives the rest
```

Claude asks which client you're targeting and follows that path:

| Client | Transport | Entrypoint |
|---|---|---|
| **Claude Desktop / Claude Code** | stdio (local process) | `src/server.ts` |
| **claude.ai** (custom connector) | Streamable HTTP (deployed URL + bearer token) | `src/server-http.ts` |

Or by hand, for the stdio path:

```bash
ant auth login            # or put ANTHROPIC_API_KEY in .env (cp .env.example .env)
printf 'CLAUDE_ENVIRONMENT_ID=%s\n' \
  "$(ant beta:environments create --transform id --raw-output < environment.yaml)" >> .env
claude mcp add managed-agents -- bun --env-file="$PWD/.env" run "$PWD/src/server.ts"
```

This quickstart creates no agents. There is no `agents/` directory and no `setup.sh`, because the server drives the agents already in your workspace. It needs one environment, which is what the second command creates from [`environment.yaml`](environment.yaml). If the workspace has no agents yet, run `./agents/setup.sh` in a sibling quickstart such as [`../slack`](../slack) or [`../chat-sdk`](../chat-sdk) first.

## Before you put it on a network

The HTTP server's bearer token lets its holder list, read, and run **every agent in the workspace** the server's Anthropic credentials belong to, and the bill goes to those credentials. Two settings narrow that, and both are in `.env.example`:

- **`ALLOWED_AGENT_IDS`**: a comma-separated list of agent IDs. When set, `list_agents` returns only those, `get_agent` and `create_session` refuse anything else, and every tool that takes a `session_id` first checks that the session belongs to one of them. Set it before you deploy.
- **`ALLOWED_HOSTS`**: the public hostname clients will use. The server binds `127.0.0.1` by default and refuses to start on another `HOST` until this is set.

See `skill.md`, "What the token can reach", for the rest.

## Tools

| Tool | Managed Agents endpoint |
|---|---|
| `list_agents` / `get_agent` | `GET /v1/agents[/{id}]` |
| `create_session` | `POST /v1/sessions` |
| `send_message` / `interrupt` | `POST /v1/sessions/{id}/events` |
| `get_session` | `GET /v1/sessions/{id}` |
| `list_events` | `GET /v1/sessions/{id}/events` |
| `archive_session` | `POST /v1/sessions/{id}/archive` |
| **`wait_for_idle`** | streams `…/events/stream` until idle, returns reply text and why the turn stopped |

## Files

| | |
|---|---|
| `environment.yaml` | The one resource this quickstart creates: the environment sessions boot from |
| `src/scope.ts` | ID validation and the `ALLOWED_AGENT_IDS` check every tool goes through |
| `src/managed-agents.ts` | Anthropic SDK calls, shared |
| `src/tools.ts` | Nine tool registrations, each declaring what it touches, shared |
| `src/server.ts` | stdio entrypoint |
| `src/server-http.ts` | HTTP entrypoint: bearer auth, Host and Origin checks, loopback by default |
| `Dockerfile` | Fly / Railway / Render / Cloud Run deploy for the HTTP path |
| `skill.md` | Mental model, setup for both clients, gotchas, debugging |

Requires `@anthropic-ai/sdk` ≥ 1.0.0. `bun.lock` is committed because the Docker build installs from it with `--frozen-lockfile`.
