# Setup tips & tricks: Claude Managed Agents as an MCP server

Things that aren't obvious from the docs and tend to cost debugging time.

---

## Mental model

### Claude Desktop is the frontend, Managed Agents is the backend

The Claude you're typing to in Desktop is a **relay**. It calls `send_message` with your words, calls `wait_for_idle` to block until the managed agent finishes, then shows you the reply. The work itself (tool use, code execution, repo edits) happens in the Managed Agents session, not in Desktop.

### Eight 1:1 tools, one shim

`list_agents`, `get_agent`, `create_session`, `send_message`, `interrupt`, `get_session`, `list_events`, `archive_session` are straight endpoint wrappers. `wait_for_idle` is the only editorial: MCP is request/response and a Managed Agents turn completes over SSE, so something has to stream-to-idle inside a tool call.

### `session_id` is the only state, and Claude holds it

`create_session` returns it, and Claude passes it to every later call. The MCP server itself is stateless.

### Two transports, one tool set

`src/tools.ts` registers the nine tools. `src/server.ts` wraps it in stdio (Claude Desktop or Claude Code spawns it as a subprocess). `src/server-http.ts` wraps it in Streamable HTTP (claude.ai reaches it over the network). Pick one.

### No agents are created here

This server drives the agents already in your workspace. Create and update them with the `ant` CLI, the Console, or another quickstart's `./agents/setup.sh`. The one resource it needs is an environment, because `sessions.create` takes an `environment_id`. `environment.yaml` defines it.

---

## Setup: Claude Desktop or Claude Code (stdio, local)

1. **Auth and environment** (one time):
   ```bash
   ant auth login            # or: cp .env.example .env and set ANTHROPIC_API_KEY
   printf 'CLAUDE_ENVIRONMENT_ID=%s\n' \
     "$(ant beta:environments create --transform id --raw-output < environment.yaml)" >> .env
   ```
2. **Agents**: if the workspace has none, run `./agents/setup.sh` in `../slack` or `../chat-sdk`. Optionally list the IDs you want reachable in `ALLOWED_AGENT_IDS` in `.env`.
3. **Register with Claude Code**:
   ```bash
   claude mcp add managed-agents -- bun --env-file="$PWD/.env" run "$PWD/src/server.ts"
   ```
   **Or with Claude Desktop**: add this to `~/Library/Application Support/Claude/claude_desktop_config.json` (macOS) and restart Desktop. Desktop does not read your shell's environment or `.env`, so the values go in the `env` block:
   ```json
   {
     "mcpServers": {
       "managed-agents": {
         "command": "/absolute/path/to/bun",
         "args": ["run", "/absolute/path/to/managed-agents/mcp-server-typescript/src/server.ts"],
         "env": {
           "ANTHROPIC_API_KEY": "<your key>",
           "CLAUDE_ENVIRONMENT_ID": "<from step 1>"
         }
       }
     }
   }
   ```
4. **Test**: in a new chat, ask *"list my managed agents, start a session with the first one, and relay this message to it: hello."*

---

## Setup: claude.ai (Streamable HTTP, remote)

Same tools, but the server runs at a public URL and claude.ai connects to it as a custom connector. Read "What the token can reach" below before step 3.

1. **Token**: generate it and keep it. The server refuses to start without one of at least 32 characters.
   ```bash
   echo "MANAGED_AGENTS_MCP_TOKEN=$(openssl rand -hex 32)" >> .env
   ```
2. **Run locally first**:
   ```bash
   bun run http   # http://127.0.0.1:3000/mcp
   ```
   To test through a tunnel (ngrok, cloudflared), add the tunnel's hostname to `ALLOWED_HOSTS`. The server answers 421 to any `Host` header it wasn't told about.
3. **Deploy**: the `Dockerfile` targets Fly, Railway, Render, and Cloud Run. Set `ANTHROPIC_API_KEY`, `CLAUDE_ENVIRONMENT_ID`, `MANAGED_AGENTS_MCP_TOKEN`, `ALLOWED_HOSTS`, and `ALLOWED_AGENT_IDS` as secrets on the platform. The image sets `HOST=0.0.0.0`, and the server will not start on a non-loopback host until `ALLOWED_HOSTS` names the public hostname. Terminate TLS in front of it. Cloudflare Workers also works: `WebStandardStreamableHTTPServerTransport` is fetch-native, so swap `process.env` for `env` and `Bun.serve` for `export default { fetch }`.
4. **claude.ai → Settings → Connectors → Add custom connector**:

   | Field | Value |
   |---|---|
   | Name | `Managed Agents` |
   | URL | `https://<your-deploy>/mcp` |
   | Authentication | Bearer token → your `MANAGED_AGENTS_MCP_TOKEN` |

   > **Team and Enterprise orgs:** adding a connector by URL is typically **org-admin only**. Individual users see a curated directory, not a URL field. An admin adds the URL and token once in org settings, and it then appears in every member's connector list to enable. That is the shape you want for rolling out to non-technical users anyway.

5. **Test**: new chat → enable the connector → same prompt as above.

---

## Relay mode (recommended Project instructions)

Without guidance, the frontend Claude will try to answer the user itself instead of relaying. Put this in a Project's custom instructions:

> You are a frontend for a backend Managed Agent reached through the `managed-agents` MCP tools. On the first user turn: `list_agents` (if needed) → `create_session` → `send_message(user text verbatim)` → `wait_for_idle` → return the `reply` verbatim. On later turns: `send_message` → `wait_for_idle`. Do not answer from your own knowledge, and do not paraphrase the backend's reply. If `wait_for_idle` returns `status: "timeout"`, tell the user it's still running and offer to keep waiting. If it returns any status other than `"idle"` or `"timeout"`, tell the user the turn stopped early and give the status.

---

## Gotchas

### What the token can reach

The caller of these tools is a model, and whoever holds the bearer token is whoever can talk to that model. The server's Anthropic credentials can see **every agent and every session in the workspace**. With no allowlist, so can the caller: `list_agents` enumerates them, `get_agent` returns their full system prompts and tool configs, `create_session` runs any of them on your bill, and any `session_id` the caller learns or guesses can be read, messaged, interrupted, or archived.

`ALLOWED_AGENT_IDS` narrows all of that to the agents you name:

- `list_agents` fetches exactly those agents and nothing else.
- `get_agent` and `create_session` refuse any other `agent_id`.
- Every tool that takes a `session_id` retrieves the session first and refuses unless its agent is on the list. That check runs before the send, interrupt, archive, or stream.
- A refusal says "not available through this server" whether or not the ID exists.

The check lives in one place, `src/scope.ts`, and `src/tools.ts` runs it from the scope each tool declares at registration. A tool whose scope doesn't match its schema throws when the server starts.

Two more layers, both independent of the allowlist: every ID is matched against `agent_…` / `sesn_…` / `sevt_…` before it reaches the API, so a model-supplied string never becomes a URL path segment unchecked. And for production, give the server an API key from a **dedicated workspace** that holds only the agents it should serve. Then the workspace boundary does the scoping and the allowlist is the second line.

### stdio = your machine, HTTP = the network

Browser claude.ai can't spawn a local process, so stdio only works with Claude Desktop and Claude Code. The HTTP path gets you claude.ai, but now the URL is public and the **bearer token is the gate** in front of everything above. The server compares it in constant time, never logs it, and answers a wrong one with a bare 401. Don't deploy without TLS, and rotate the token like any API key.

### The Host and Origin checks

`src/server-http.ts` answers 421 unless the `Host` header is one it was told about: the loopback names by default, or `ALLOWED_HOSTS`. It answers 403 to any request that carries an `Origin` header not in `ALLOWED_ORIGINS`. Server-to-server MCP clients send no `Origin`, so this only stops browsers. Together they close DNS rebinding against a server running on your laptop, where a web page you visit resolves its own hostname to `127.0.0.1` and talks to your local port.

### Replies are untrusted text

`wait_for_idle` and `list_events` hand the backend agent's words to the frontend model. That agent may have read web pages or repo files, so treat its output as data. The tools return it inside a JSON text block, the tool descriptions are fixed strings, and `list_events` clips each field at 4,000 characters and returns a page of at most 500 events. The relay instructions above tell the frontend to pass the reply through, not to act on it.

### `idle` means finished, and nothing else does

`wait_for_idle` returns `status: "idle"` only when the agent ended its turn. `requires_action` means it is parked on a tool approval or a custom tool result that this server has no way to supply. `retries_exhausted` and `budget_reached` mean it gave up or hit its cap. `refusal` means its response was refused, for example by a safety classifier. `terminated` means the session is gone. In each of those, `reply` may hold a half-finished preamble. `timeout` means it is still running.

### Long turns vs tool timeout

`wait_for_idle` blocks, and the deadline is real: a timer drops the stream at `timeout_sec` even if the session emits nothing. If the agent runs for minutes (big repo clone, many tool calls), the MCP client may time out the tool call first. Mitigations: pass a smaller `timeout_sec` and loop (`status: "timeout"` comes with `last_event_id`, so call again), or have Claude poll `get_session` + `list_events(after_id=...)`.

Over HTTP there is a second clock. Nothing is written to the response while the agent works, and Bun closes a connection that has been silent for `idleTimeout` seconds (10 by default). Proxies and load balancers do the same. `src/server-http.ts` sets the transport's SSE keep-alive comment to every 5 seconds and Bun's `idleTimeout` to 30, so a quiet wait survives. If a proxy in front of your deploy still cuts long calls, its own idle timeout is shorter than 5 seconds or it buffers SSE.

### Billing

Usage bills to the Anthropic credentials in the server config, not to the chat user's account. That's the point (non-technical users, no keys), but size the workspace limits accordingly. An agent-level session budget is the other lever.

### Deliberately not exposed

| Endpoint | Why not |
|---|---|
| `agents.archive` | Permanent, no undo. One bad tool call bricks a prod agent |
| `agents.create` / `update` | Authoring belongs in the `ant` CLI or the Console, not a chat turn |
| `sessions.list` | Would enumerate every session in the workspace. Add it only with the allowlist filter `listAgents` uses |
| `sessions.delete`, `environments.*` | Destructive infra ops |
| `vaults.*`, `credentials.*` | Secrets |
| `sessions.resources.add` | Needs tokens or file IDs the chat user won't have |

Adding one is a function in `src/managed-agents.ts` plus a registration in `src/tools.ts` with its scope.

---

## Debugging

| Symptom | Check |
|---|---|
| Desktop shows no `managed-agents` tools | Config path wrong, or `bun` not on PATH for the Desktop process (use an absolute path to `bun`). Check Desktop's MCP logs. |
| `CLAUDE_ENVIRONMENT_ID is required` | Env block missing from the Desktop config. stdio servers don't read your shell's env. With Claude Code, check the `--env-file` path. |
| `ALLOWED_AGENT_IDS has an entry that is not an agent ID` | A typo or a stray space-separated value. The list is comma-separated `agent_…` IDs, and the server stops on a bad one so a typo can't pass for a working allowlist. |
| A tool answers "not available through this server" | The agent, or the session's agent, is not in `ALLOWED_AGENT_IDS`. The message is the same if the ID doesn't exist. |
| `wait_for_idle` returns empty `reply` | The agent went idle without emitting text (for example only tool calls), or `status` is not `"idle"`. `list_events` shows the full log. |
| Every turn starts a new session | Claude isn't threading `session_id`. Tighten the Project instructions. |
| `FATAL: MANAGED_AGENTS_MCP_TOKEN must be set` | Not in `.env`, or shorter than 32 characters. `bun run http` loads `.env` from this directory. |
| `FATAL: HOST=… is not loopback, so ALLOWED_HOSTS is required` | You set `HOST=0.0.0.0` (the Docker image does). Name the public hostname in `ALLOWED_HOSTS`. |
| HTTP 421 | The `Host` header isn't in `ALLOWED_HOSTS`. Add the tunnel or deploy hostname, with the port if the client sends one. |
| HTTP 403 | The request carried an `Origin` header that isn't in `ALLOWED_ORIGINS`. A browser is calling, not an MCP client. |
| HTTP 401, or the connector shows "couldn't connect" | URL wrong, server not reachable, or token mismatch. |
